# Connectors

## How tool references work

Plugin files use `~~category` as a placeholder for whatever tool the user connects in that category. This plugin is built around Common Room as the primary data source — but some workflows benefit from an optional calendar integration.

## Connectors for this plugin

| Category | Placeholder | Included servers | Other options |
|----------|-------------|-----------------|---------------|
| Calendar | `~~calendar` | Google Calendar (via MCP) | Outlook / Microsoft 365 Calendar |
| Conversation intelligence | `~~conversation intelligence` | Zoom (via MCP) | Gong |

## Common Room MCP

The Common Room MCP server (`mcp.commonroom.io/mcp`) is the primary data source for all skills and commands in this plugin. It is listed in `.mcp.json` and must be connected and authenticated for the plugin to function.

## Calendar (Optional)

The `~~calendar` connector is used in two skills:
- **call-prep** — to automatically pull attendee names from upcoming meetings
- **weekly-prep-brief** — to fetch all external meetings scheduled in the next 7 days

If no calendar is connected, both skills gracefully fall back to asking the user for meeting details manually. The calendar connector is entirely optional.

To connect a calendar, install a compatible calendar MCP server and ensure it is authenticated. The plugin will automatically detect and use it when available.

## Conversation Intelligence (Optional)

The `~~conversation intelligence` connector is used in **call-prep** to log what came out of a call from its transcript and analysis. If none is connected, the skill asks the seller for notes instead.
