# Common Room Plugin

GTM workflows powered by Common Room — account research, contact research, call prep and follow-up, personalized outreach, prospecting, account and champion watchlists, contact actions, manager reporting, ROI attribution, and weekly briefings.

## Overview

This plugin connects Claude to Common Room's MCP server and equips it with ten skills covering the most common rep workflows. Every output is grounded in real Common Room signal data — 1st-party product signals, 2nd-party community signals, 3rd-party intent signals, and research from RoomieAI and Spark.

## Contact Data and Opt-Out

Contact data comes from the tools your workspace connects to Common Room (CRM, product, community, website) and from Common Room's enrichment and Prospector data. Common Room processes data from your connected tools on your company's behalf, under its agreement with your company. The basis for enrichment and Prospector data is Common Room's legitimate interests in providing business contact data, whether it comes from licensed vendor datasets or publicly available sources. See the [Privacy Notice](https://www.commonroom.io/privacy-policy/).

Common Room aggregates data from multiple third-party data vendors and publicly available sources. These vendors provide commercially licensed datasets covering professional contact information.

Individuals whose data appears in Common Room's enrichment database have the right to request deletion from Common Room's enrichment database under applicable privacy laws. Individuals can submit a request to opt out of the sale of their data through this [Zoom Common Room data subject rights request form](https://zoom.us/dsar-form). In California, individuals can use the state's [Delete Request and Opt-Out Platform (DROP)](https://privacy.ca.gov/drop/) to submit a single deletion request that covers all registered companies, including Common Room.

## Requirements

- **Common Room MCP** (`mcp.commonroom.io/mcp`) must be connected and authenticated. This is the primary data source for all plugin functionality.
- **Calendar connector** (optional) — enables automatic meeting lookup in `call-prep` and `weekly-prep-brief`. If not connected, both skills ask the user for meeting details instead.
- **Conversation intelligence connector** (optional) — Zoom or Gong transcripts for logging calls in `call-prep`. Without one, the skill asks for your notes.
- **Allowed actions** — sequence enrollment, call lists and CRM export need a workspace admin to turn them on under Settings → OAuth clients → Allowed actions.
- **Salesforce opportunities** — `roi-attribution` needs opportunities mapped into Common Room.

## Skills

Skills are triggered conversationally. Describe what you want and Claude will load the right skill automatically.

| Skill | Trigger phrases |
|-------|----------------|
| `account-research` | "Research [company]", "tell me about [domain]", "who's on the buying committee at [company]" |
| `contact-research` | "Who is [name]", "look up [email]", "research [contact]", "is [name] a warm lead" |
| `call-prep` | "Prep me for my call with [company]", "log my call with [company]", "what came out of my call" |
| `compose-outreach` | "Draft outreach to [person]", "write an email to [name]", "compose a message for [contact]" |
| `prospect` | "Find companies that match [criteria]", "build a prospect list", "qualify this attendee list" |
| `watchlist` | "What changed on my accounts", "which of our champions changed jobs", "what should I work on today" |
| `contact-actions` | "Put everyone who [signal] into [sequence]", "push [segment] to the call list", "did that go through" |
| `manager-report` | "How's my team doing", "prep me for a 1:1 with [rep]", "which plays did my team work" |
| `roi-attribution` | "How much closed-won have we had since [date]", "did the [play] lead to pipeline" |
| `weekly-prep-brief` | "Weekly prep brief", "prepare my week", "what calls do I have this week" |

## Commands

Two commands for complex workflows that benefit from explicit invocation:

| Command | Usage |
|---------|-------|
| `/generate-account-plan <company>` | Comprehensive strategic account plan with stakeholder mapping, engagement analysis, opportunities, risks, and action items |
| `/weekly-brief [date range]` | Generate a full weekly prep briefing (defaults to next 7 days) |

## What Each Skill Produces

**Account Research** — Handles four patterns: full overviews, targeted field questions, honest sparse-data responses, and combined MCP data + LLM reasoning. Includes web search for recent news. Automatically scopes to "My Segments." Finds companies not yet in Common Room in Prospector and maps the buying committee, with candidates for the gaps.

**Contact Research** — Lookup by email or name+company. Returns identity, CRM fields, scores, website visits, activity history, Spark analyses, and conversation starters. Finds people not yet in Common Room in Prospector by name and company.

**Call Prep** — Company snapshot, per-attendee profiles, signal highlights, tailored talking points, likely objections, and recommended call outcome. Prioritizes Gong/call recording activity. Calendar-aware if connected. After the call, logs activities, an account note and role tags from the transcript or your notes.

**Compose Outreach** — Three personalized formats (email, call script, LinkedIn message) grounded in Common Room signals and web search hooks. Tailored to the user's company positioning when available. Enrolls the contact in the right sequence, with RoomieAI messages you can review and edit first.

**Prospecting** — Distinguishes between net-new companies (ProspectorCompany) and existing accounts (Organization). Supports iterative refinement and lookalike search ("find companies like [X]"). Prospector firmographics fill in net-new results; paste a list to qualify it against your ICP; save the fits to a segment.

**Weekly Prep Brief** — Full briefing covering every external call in the next 7 days: company snapshot, attendee profiles, signals, and recommended objectives per meeting.

**Watchlist** — Sweeps your accounts and champions for what changed since the last check: intent spikes, new people engaging, buyers who left, champions who moved to a new company. Scores each champion's new company against your ICP, ranks what to act on, and hands the follow-up to research, outreach or Contact Actions. Works well as a scheduled run.

**Contact Actions** — Builds an audience from named contacts, a segment, a filter or a signal; adds exclusions; previews the count and a sample; enrolls them in a sequence or campaign, adds them to a call list, or exports them to the CRM with one approval; and reports results per contact, with fixes for failures.

**Manager Report** — Team snapshot with team totals and per-rep activity counts, 1:1 prep with coaching flags, which plays the team worked, and trends. It never scores or ranks reps. Any list in the report can become a segment.

**ROI Attribution** — Agrees your definitions of pipeline, won and "touched" first, then counts Salesforce outcomes and attributes them to rep activity by account or contact, labels correlation honestly, and can save the attributed accounts as a segment.

## Setup

1. Ensure the Common Room MCP server is connected and authenticated in your Cowork settings.
2. (Optional) Connect a calendar MCP server for automatic meeting lookup in call prep and weekly briefings.
3. Install this plugin. All skills and commands are available immediately.

## User Context

All skills that scope to a user's territory automatically fetch the `Me` object from Common Room. This provides the user's profile, role, and "My Segments" — ensuring queries default to their territory. See `references/me-context.md` for details.

When company context is available, skills tailor recommendations to the user's product and ICP. See `references/my-company-context.md` for details.

## Customization

See `CONNECTORS.md` for details on the calendar connector and how tool references work.
