---
name: compose-outreach
description: "Generate personalized outreach messages using Common Room signals, and enroll the contact in a sequence when the seller wants to send. Triggers on 'draft outreach to [person]', 'write an email to [name]', 'compose a message for [contact]', 'enroll [person] in [sequence]', 'send this', 'add them to a sequence', or any outreach drafting request."
---

# Compose Outreach

**Company context** means what the user's company sells and who it sells to (its ICP). Load it only when a step uses it (fit, ICP or positioning), not for plain lookups. `Me.company` gives the company's name, domains and a summary; if that's empty, look the company up as an Organization, then search the web; if neither helps, ask the user once per session.

## Outreach Process

### Step 1: Look Up the Target

Retrieve the target company and/or contact from Common Room: recent product activity and engagement, community activity, third-party intent signals (job postings, news, funding) and relationship history (prior contact, meetings, email opens).

If the user named a person, research that contact. If only a company was given, pick the best contact by title, engagement and role.

Contacts who have opted out are left out, so they can't be researched, drafted for or enrolled here.

### Step 2: Web Search for External Hooks (If CR Signals Are Thin)

When Common Room returned strong signals, use them and skip web search. When they're thin, or the user asks for external hooks, search:
- `"[company name]" funding OR acquisition OR launch OR announcement` — last 30 days
- `"[contact full name]" "[company name]"` — recent articles, interviews, posts or talks

Prefer hooks under two weeks old that are public and signal change (growth, new role, new product, new market).

### Step 3: Spark (If Available)

Read the contact's Spark summary (`sparkSummary`) for persona, background and influence signals, and use it to set tone and angle.

### Step 4: Identify the Best Hooks

Pick the 1–3 strongest hooks, ranked by recency (last 7–14 days), specificity (a concrete action they took, such as a community question or a new hire wave, not "I noticed you're a customer" or an industry trend) and relevance to what the user's product delivers.

### Step 5: Generate All Three Formats

Write an email, a call script and a LinkedIn message from the strongest hooks, clearly labeled, following `references/outreach-formats-guide.md`. Warm and conversational for inbound or community signals; more formal for cold or executive outreach. With company context, ground the value bridge in the user's product and positioning.

### Step 6: Annotate Your Choices

After the drafts, add 2–4 sentences: which signals were used and why, any assumptions, and alternative angles.

Then offer: "Want me to enroll [Name] in a sequence with this angle?"

### Step 7: Enroll (When the Seller Wants to Send)

Only when the seller asks to send or enroll. Never enroll unasked.

1. **Check the contact is saved.** Enrollment needs a Common Room contact ID. If the target came from web search or Prospector, offer to save them with commonroom_create_object first.
2. **Pick the sequence.** List enrollment destinations with commonroom_list_action_destinations (action enroll_in_sequence). Recommend the one whose name or steps fit the hook from Step 4, and say why. Ask for the sending mailbox when the provider needs one; Zoom Engage sends as the seller by default. If the Sequences category is disabled, stop and say a workspace admin can allow it.
3. **Reconcile the messages.** If the destination uses RoomieAI prompts, get each contact's draft with commonroom_get_message_drafts (up to 10 contacts per call). Compare each draft with the hook. Propose edits that work the hook in while keeping the admin's prompt and voice. Show the final snippets, and say that they fill RoomieAI slots in the sequence's own template (not the whole email), and that edits stay on the contact and are used in later enrollments too. If the destination has no RoomieAI prompts, say the sequence's existing content is sent, not the email drafted here.
4. **Enroll.** One approval covers the contacts, sequence, sender and final snippets. Call commonroom_enroll_in_sequence with contactIds and the edited messages. Say that this sends real outreach on the sequence's schedule.
5. **Check.** Read commonroom_list_action_logs with the runId and report each contact's outcome: succeeded, failed (with the reason) or pending. Don't retry automatically: a repeat starts a new run and can enroll contacts twice. Offer to rerun only the failed contacts, after the seller agrees.

More than 10 contacts, or a filter instead of names: hand off to contact-actions.

## Output Format

```
## Outreach for [Name / Company]

### 📧 Email

**Subject:** [Subject line]

[Email body — 3–5 sentences]

---

### 📞 Call Script

**Opening:**
[Opening line — conversational, 1–2 sentences]

**Value Bridge:**
[Why you're calling and why now — 2–3 sentences tied to a signal]

**Ask:**
[Single, low-friction ask — e.g., 15-minute call, specific question]

---

### 💼 LinkedIn Message

[Under 300 characters. Warm, personal, no pitch.]

---

### Signal Notes
[2–4 sentences: which signals were used, why, and any alternative angles]
```

After enrollment (Step 7), add:

```
### Enrollment
**Sequence:** [name] ([provider]) · **Sender:** [mailbox]
**Why this sequence:** [one sentence tied to the hook]

| Contact | RoomieAI field | Final message | Edited? |
|---|---|---|---|

**Result:** [succeeded / failed with reason / pending] per contact
```

## When Signal Data Is Sparse

If Common Room returns little on the target (no activity, no scores, no Spark), web search becomes the personalization source. If that also returns little, don't draft: show only what was found, say what's missing, and ask the user for prior-conversation context or a reason to reach out now. Never reference a signal that Common Room or web search didn't return, and don't offer enrollment without a real hook.

## Reference Files

- **`references/outreach-formats-guide.md`** — detailed format rules, examples, and tone guidelines for each channel
