---
name: contact-actions
description: "Act on a set of contacts — named contacts, a segment, a filter, or everyone showing a signal: build and clean the audience, preview it, then enroll them in a sequence or Salesforce campaign, add them to a call list, or export them to the CRM, and report results for every contact. Also checks how earlier runs went. Triggers on 'put everyone who [signal] into [sequence]', 'enroll [contacts] in [sequence]', 'push [segment] to the call list', 'run a call blitz on [signal]', 'export [contacts] to Salesforce', 'did that go through', 'why did [contact] fail'."
---

# Contact Actions

Turn an audience into an action. The value is the audience — who qualifies, who must be left out — and matching the action to the signal. The action itself is one step, and every run ends with results per contact.

For one to ten named contacts with personalized messages, compose-outreach drafts first and then enrolls.

**Company context** means what the user's company sells and who it sells to (its ICP). Load it only when a step uses it (fit, ICP or positioning), not for plain lookups. `Me.company` gives the company's name, domains and a summary; if that's empty, look the company up as an Organization, then search the web; if neither helps, ask the user once per session.

## Step 0: Load Context

Fetch the `Me` object for the user's segments. Default the audience to "My Segments" unless the seller asks for a wider one.

## Step 1: Define the Audience

The run takes exactly one of:
- **Named contacts (1–50):** find their contact IDs with commonroom_list_objects. Anyone not in Common Room must be saved first with commonroom_create_object. Champions who changed jobs come from the moves the seller approved in watchlist; pass them as named contacts.
- **A segment, filter or signal (up to 1,000):** build a contact filter. Check field names and values with commonroom_get_catalog; never guess them.

| Seller says | Filter on |
|-------------|-----------|
| "visited the pricing page this week" | contact web visits to /pricing in the last 7 days |
| "high intent" | lead score percentile, intent topics, or the workspace's intent score |
| "in the Enterprise segment" | segment membership |
| "attended the webinar" | activity type and date, or the segment the list was saved to |
| "at ICP accounts" | organization filters for the ICP from the company context |

If the signal is ambiguous ("engaged contacts"), propose a concrete filter and confirm it.

## Step 2: Clean the Audience (Filter Runs)

Add these exclusions unless the seller says otherwise, and list the ones you added:
- **Customers** — for net-new outreach
- **Teammates**
- **Unreachable** — contacts without the email (sequences) or phone (call lists) the destination needs
- **Recently sequenced** — contacts sent to a sequence in the last 30 days, where the workspace exposes that as a filter

If an exclusion can't be expressed as a filter in this workspace, say so instead of skipping it silently.

Contacts who have opted out are left out of every audience, so they won't appear in previews and can't be enrolled, added to a call list or exported.

## Step 3: Preview (Filter Runs)

Run commonroom_list_objects with the final filter and `"recordCount"` in properties for the total. Show the count, a plain-language filter summary, the exclusions, and 5–10 sample rows with the signal that qualified each. If more than 1,000 match, narrow it; the action would refuse the run. If fewer than 5 match, offer to widen it.

## Step 4: Pick the Action, Destination and Sender

| Goal | Action | Sends messages? |
|------|--------|-----------------|
| Sequence, cadence or flow (Outreach, Salesloft, HubSpot, Gong, Apollo, Groove, Nooks, Smartlead, Zoom Engage) | enroll_in_sequence | Yes, now and on the sequence's schedule |
| HubSpot workflow | enroll_in_sequence | Runs the workflow's own automation (property updates, tasks, emails); describe it as that, not as an email send |
| Salesloft AI email task (a RoomieAI email the owner reviews and sends from Salesloft) | enroll_in_sequence | No; the rep sends it |
| Salesforce campaign | enroll_in_sequence | Can start the customer's own automation |
| Dialer call list | add_to_call_list | No |
| Create or update in the CRM | export_to_crm | No; overwrites fields on existing records |
| Add people to Outreach as prospects, without a sequence | export_to_crm | No |

With commonroom_list_action_destinations for that action: `kind: provider` lists connected providers (for a CRM export, the provider ID is the destination); `kind: destination` lists that provider's sequences, campaigns or call lists; `kind: sender` lists who can send. Enrollment in Apollo, HubSpot, Groove, Nooks, Outreach, Salesloft or Gong needs a sender; Zoom Engage sends as the seller by default; a Salesloft AI email task needs the Salesloft user whose queue gets it; HubSpot workflows take no sender; export_to_crm to Salesloft or Outreach needs the Salesloft user or Outreach mailbox who will own the people. For Gong, HubSpot, Outreach and Zoom Engage, pass the sender when listing destinations so personal flows and sequences show up.

Recommend one destination and say why. If the action category isn't allowed, stop: a workspace admin can allow it under Settings > OAuth clients > Allowed actions.

## Step 5: Messages (Enrollment, Named Contacts)

If the destination uses RoomieAI prompts, offer to review messages first with commonroom_get_message_drafts, 10 contacts per call until every named contact is covered, and apply the seller's edits. Edits are saved on the contact and reused in later enrollments. Filter runs can't carry edits; RoomieAI writes messages at send time for contacts without a saved edit. Say so.

For a Salesloft AI email task, drafts are a preview only: omit messages from the run, and tell the seller to edit the email in Salesloft before sending.

## Step 6: Confirm and Run

Never run without the seller's approval. One approval covers the audience (or count and filter), action, destination, sender and any edited messages, and says what can't be undone for that destination: a sequence, cadence or flow sends real outreach now and on its schedule, a HubSpot workflow runs its own automation and can send emails on its own, a Salesloft AI email task queues an email for the rep to review and send, a CRM export overwrites fields on existing records, edited RoomieAI messages stay on the contact for later enrollments, and RoomieAI writes any message without a saved edit at send time:

> "Enroll 214 contacts in **Pricing Intent — Q4** (Outreach), sending from jane@acme.com. This sends real emails on the sequence's schedule. Go ahead?"

Then call commonroom_enroll_in_sequence or commonroom_push_contacts. Report the runId and any contacts rejected up front. Never chain a second run without asking.

## Step 7: Report Results

Read commonroom_list_action_logs with the runId, following `nextCursor` until `hasMore` is false; a run can hold up to 1,000 contacts. Outcomes arrive after the run starts; if most are pending, say so and offer to check again.

```
## [Action] — Results
**Run:** [runId] · [destination] · [N] contacts
- Succeeded: [N]
- Failed: [N]
- Pending: [N]

| Failure reason | Contacts | Fix |
|---|---|---|
```

| Failure | Fix |
|---------|-----|
| Action category not allowed | A workspace admin allows it |
| Missing email or phone | Skip the contact, or find and save the detail first |
| Sender not allowed | Pick another sender the seller may use |
| Provider quota reached | Wait for the reset, then rerun the failed contacts |
| Permission denied | The seller needs export permission from an admin |

Only report reasons the log shows. Never retry automatically: a repeat starts a new run and can enroll contacts twice. Offer to rerun only the failed contacts once the cause is fixed and the seller agrees.

## Checking Earlier Runs

For "did that go through" or "why did [contact] fail" outside a run started in this conversation, read commonroom_list_action_logs by `contactId`, by `mine`, or by `workflowId` (find it by name with commonroom_list_workflows), and summarize the same way.
