# Contact Signals — Interpretation Guide

## Contact Signal Types

### Activity Signals

| Signal | Interpretation |
|--------|---------------|
| Email open / reply | Actively aware of your org; replied = higher intent |
| Meeting attended | Relationship established; note meeting type (demo, QBR, etc.) |
| Community post or reply | Has a question, problem, or idea — high engagement signal |
| Support ticket opened | Experiencing friction — empathy opportunity |
| Documentation page visited | Researching a specific area — note which pages |
| Product login | Active user — check frequency and recency |
| Event registered/attended | Strong engagement and intent signal |

### Relationship Signals

| Signal | Interpretation |
|--------|---------------|
| No activity in 30+ days | Relationship cooling — gentle check-in appropriate |
| No activity in 90+ days | Dormant — may need re-engagement from a different angle |
| Consistent activity across multiple channels | Champion or highly engaged user — high-value contact |
| Activity spike after dormancy | Something changed — investigate why |

### Job / Professional Signals

| Signal | Interpretation |
|--------|---------------|
| Recent job change (new company) | Warm intro opportunity at new company; relationship may shift at old one |
| Promotion at same company | Growing influence — relationship becomes more valuable |
| Title change to decision-maker role | Upgrade the relationship strategy |
| Company expansion (new hires in their team) | Budget may be available; expansion opportunity |

## Spark Persona Classification

- *Champion* — daily user, advocates internally
- *Economic Buyer* — holds budget authority, may not use product directly
- *Technical Evaluator* — evaluates fit and integration, influences technical decisions
- *End User* — primary product user, influences renewal through NPS/feedback
- *Gatekeeper* — controls access, must be navigated carefully

## Conversation Starters

A strong starter references something specific, shows homework, opens a door without forcing one, and connects to value.

- "I saw your question in the community about [topic] — we just released a feature that addresses exactly that. Would it be useful to walk through it?"
- "Your team's usage of [feature] jumped last month — curious if you're running into [common blocker] at that stage."
