---
name: manager-report
description: "Help a sales manager see how their team uses Common Room — a weekly or monthly team snapshot, 1:1 prep for one rep, coaching flags (inactive, researching but not sending, task backlog), which plays the team worked, and trends — and turn any list in the report into a segment. Also serves admins reporting across teams. Use for 'how's my team doing', rep activity, adoption and play activity. For pipeline, meetings or revenue tied to that activity, use roi-attribution."
---

# Manager Report

Answers come from `commonroom_query_analytics`, which totals on the server: one call returns a small table. Never page through action rows to count things yourself.

Don't score, rank or compare named reps. Team totals are fine, and so are per-rep raw counts listed in alphabetical order, not sorted by a metric.

## 1. Find "my team" (once per conversation)

1. `commonroom_list_objects` objectType `Me` → the caller's `id` and `personas`.
2. Teams they manage: objectType `Persona`, filter `{"type":"and","clauses":[{"type":"stringFilter","field":"managedBy","params":{"op":"eq","value":"<Me.id>"}}]}`. Pass those ids as `filters.personaIds`; sub-teams are included.
3. None returned → they manage no team in Common Room. Fall back to the team in `Me.personas` only if they say it's theirs, or ask which team.
4. Managers can query only the teams they manage and their sub-teams; anything else is denied. Say so plainly if a request fails that way. Admins and owners can query any team; for the whole workspace, list Personas (no filter, limit 1000) and pass every id with null `parentId`.

Other names: a team by name → list Personas and match, allowing abbreviations ("BDR" → "Business Development Representative"). A rep by name → `groupBy: ["rep"]` on the team and read `repId`. A play by name → objectType `Segment`, `stringFilter` on `segmentName` `like`; near-duplicates are common, so ask or say which you used.

## 2. Time

Pass `time.timeZone` (the user's zone). "This week" / "last month" → `start`/`end` with the zone's offset at each edge, end exclusive. The offset can differ between the two edges across a daylight-saving change. Rolling → `range` (`P7D`, `P30D`). Max one year. Managers think in weeks: default to the last full week, Monday to Monday, unless asked.

## 3. Manager questions

**Team snapshot** — "how's my team doing?"
1. Context: `actions` by `["rep","week"]` over the last 8 weeks including the current partial week. This shows who is new, dormant, bursty or collapsing. Read it before flagging anyone.
2. Per rep: `contactsResearched`, `recordsActioned`, `tasksMarkedDone`, `tasksDisqualified` by `["rep"]`. Lists every rep with `lastActiveAt` (latest page view) and `lastActionedAt` (latest action), both not limited to the window.
3. Sequence sends per rep: `records` by `["rep"]`, `filters.repMetrics: ["recordsAddedToSep"]`, `sepDestinations` = the sequence destinations (see **Sends**). These are distinct contacts, so they're lower than an `actions` count.
4. Open tasks: `tasksOpen` by `["rep"]`, `time.asOf` today and again a week ago, for the change.
5. Calls 2–3 for the previous period, for the change column.
Show one table, reps in alphabetical order: rep · researched · actioned · sent to sequence · tasks done · disqualified · open tasks (change) · change vs last period · last action. Then two or three sentences about the team.

**Coaching flags** — 1:1 prep only (name the number; compare the rep only with their own earlier weeks, never with other reps or the team):
- New or returning: no actions in the 8-week context before the last two weeks. The context can't tell a new rep from one back after a long gap, so say "new or returning"; don't flag them for low numbers.
- Dormant: no action for 90+ days (`lastActionedAt`). May have left the team; suggest checking.
- Active but not acting: page views in the window, 0 on every metric.
- Big drop: under half their own average of the previous 4 weeks, not just under last week.
- Researching but not sending: sequence sends under a quarter of their own `contactsResearched`.
- Disqualifying a lot: `tasksDisqualified` more than half of `tasksMarkedDone`.
- Backlog growing: `tasksOpen` up week over week while their tasks done fall. Open-task totals are often whole segments assigned automatically, so the change matters, not the size.
- Outlier: a value over 10× the rep's own weekly average usually means bulk or automated activity. Say "verify before reading as performance".
These are prompts for a conversation, not verdicts; say so once.

**1:1 prep** — one rep:
1. Reuse their rows from the team snapshot if you have it; otherwise run snapshot steps 1–5 with `memberIds: [rep]`.
2. Trend: `records` by `["week","repMetric"]` with `repMetrics: ["contactsResearched","tasksMarkedDone"]` over the last 8 weeks, and sequence sends separately: `records` by `["week"]` with `repMetrics: ["recordsAddedToSep"]` and `sepDestinations` = the sequence destinations (see **Sends**). Fill missing weeks with 0 and list them oldest first.
3. What they worked: `records` by `["segment"]` with `repMetrics: ["recordsActioned"]` over the last 4 weeks.
4. Five recent actions (see **Drill-down**), with names and titles.
Output: their numbers beside their previous period, the trend in one line, top plays, the recent actions, the coaching flags that apply, and 2–3 talking points drawn from the numbers.

**Which plays my team worked**: `records` by `["segment"]` with `repMetrics: ["recordsActioned"]` (or sequence sends per **Sends**), sort desc, limit 10; then `records` by `["segment","rep"]` with `segmentIds` for the top 3. Null segment = work outside any play.

**Trend**: `records` by `["week"]` or `["month"]`, plus `["rep"]` or `["repMetric"]`, with `filters.repMetrics`. One call, not one per period.

**Adoption** ("how many of my reps use it"): `repsActive`, `repCount`, `groupBy: []`, per team. There is no per-rep grouping; for one rep use `memberIds`.

## 4. Metric reference

| Metric | Counts | Groupings |
| --- | --- | --- |
| `contactsResearched` | Contacts the rep viewed, opened profiles of, copied email/phone of, emailed | `rep`, `team`, `segment`, pairs |
| `recordsActioned` | Records the rep messaged, sent somewhere, changed segment status on, completed a task for | same |
| `tasksMarkedDone` / `tasksDisqualified` | Segment tasks the rep completed / disqualified | same |
| `tasksOpen` / `tasksAssigned` | Tasks assigned now (latest daily snapshot) | `rep`, `team`; `time.asOf` |
| `recordsAddedToSep` | Contacts sent to each destination, success or not | must include `sepDestination` |
| `repsActive`, `repCount` | Reps with any action or page view / reps covered | `[]` (`repCount` also `team`) |
| `actions`, `records` | Action count / distinct records, filtered by `repMetrics` | any of rep, team, segment, sepDestination, repMetric, actionType, recordType, month, week |

`filters.repMetrics` and `sepDestinations` work only with `actions`/`records`; passing them with another metric errors with "applies only to repAction metrics".

**Sends.** A workflow often sends one contact to several destinations (an Outreach sequence plus a Salesforce export). Get the destination names in use once: `actions` by `["sepDestination"]` with `repMetrics: ["recordsAddedToSep"]`. Sequences are `addTo…Sequence`; `exportTo…` and `create…Prospect` create CRM records. Report sequence sends unless asked otherwise, and never add sequence and CRM numbers together.

**Reading results.** A missing rep/week/segment row means 0. `team` rows are each rep's own team, so sub-teams appear separately — roll them up if the manager thinks of one team. Team totals add per-rep values (a contact two reps worked counts twice). `records` counts a record once per rep per period, so weekly rows can sum to more than the whole window. On a 400, the message names the allowed combination; fix and retry once.

## 5. Drill-down

Only when asked, or five rows for 1:1 prep: `metrics: ["actions"]`, `groupBy: ["action"]`, same filters, `limit` 25 at most (larger pages exceed the response size). Rows: date, rep, action type, play, destination, `status` (failed sends included — show it), contact email, domain, `recordId`. For names and titles, `list_objects` with `id` and `properties: ["fullName","title"]`, one call per contact, so only for the rows shown.

## 6. Present

- Lead with one sentence a manager can act on ("Two of your eight reps sent nothing to sequences last week."), then the table.
- State the window, time zone and which teams are covered.
- Say what a metric counts when it matters ("sends count attempts, successful or not").
- Offer a chart for trends, as a chart or doc artifact if the client supports one.
- Activity isn't an outcome. For pipeline or meetings, hand off to roi-attribution.

## 7. Turn a list into a segment

When a drill-down gives the manager a list worth acting on — "contacts Sam researched but never sent", "records the team actioned in the Job Change play" — offer to save it as a segment.

1. Collect the `recordId`s from the drill-down rows (page with the cursor until the list is complete). Keep contacts and organizations separate; one segment holds one record type.
2. Create the segment with commonroom_create_segment (no filter, `entityType` `contact` or `organization` to match the records, named after the report and window), then add the records with commonroom_update_object, up to 100 per call.
3. Ask before creating: show the name, record type and count, and check for an existing segment of that name with commonroom_list_objects. Then report what was added and anything rejected, with the reason.
4. Offer the next step: enrolling the segment's contacts or adding them to a call list (contact-actions).
