# Common Room Prospector — Usage Guide

## The Two Object Types (Critical)

Never conflate these — they have different fields and filter sets.

| | `ProspectorCompany` (Net-New) | `Organization` (Already in CR) |
|---|---|---|
| **Source** | Common Room's external data graph | CR workspace (full profile + signal history) |
| **Available fields** | Company name, domain, size, industry, capital raised, revenue, location | Everything — signals, scores, CRM data, RoomieAI, community activity |
| **Available filters** | Firmographic and technographic only | All firmographic plus signal-based, score-based, segment-based, and CRM filters |
| **Use for** | Territory planning, top-of-funnel list building | Prioritizing warm accounts, expansion candidates, intent signals |

## Deciding Which Object Type to Use

| User says... | Likely object type |
|-------------|-------------------|
| "Which of my accounts are showing buying signals?" | `Organization` |
| "Find fintech companies in London I haven't talked to" | `ProspectorCompany` |
| "Find new companies matching our ICP" | `ProspectorCompany` |
| "Show accounts that haven't engaged in 90 days" | `Organization` |
| Ambiguous — could apply to both | Ask: "Are you looking for net-new companies, or filtering accounts already in your workspace?" |

## Iterative Refinement

- Start with the user's initial criteria
- For large results (50+), return count first: "I found 500 results. Want to narrow by size or tech stack?"
- Accept follow-up refinements as filter adjustments — not a fresh search
- Suggest relaxing criteria if results are fewer than 5

## Common Pitfalls

- **Conflating object types** — Never mix ProspectorCompany and Organization results in the same list.
- **Not scoping to "My Segments"** — When querying Organization records, scope to the user's segments by default.
- **Over-filtering** — If under 5 results, suggest relaxing one criterion.
