---
name: roi-attribution
description: "Tie Common Room rep activity to Salesforce outcomes (opportunities, pipeline, closed won). Agrees the customer's definitions first (stages, opp types, amount, match rule, timing), then counts outcomes and attributes them to rep actions where the data allows, and can save the attributed accounts as a segment. Use for ROI, attribution, 'did Common Room source or influence this pipeline', play or rep impact on deals, and QBR/EBR value reports. For activity-only questions use manager-report."
---

# ROI and Attribution

Every customer defines "pipeline", "won" and "touched by Common Room" differently. The definitions are the deliverable: agree them before computing, and repeat them with every number.

Tools: `commonroom_get_catalog`, `commonroom_list_objects` (CRM records), `commonroom_query_analytics` (rep actions), `commonroom_list_action_logs` (per-contact workflow history; only where contact actions are enabled).

## What can be answered

| Question shape | Path | Result |
| --- | --- | --- |
| Outcome counts and amounts (won, created, by month/type/stage) | Step 3 | Exact |
| One rep / one segment / one month of actions → which accounts opened opps | A | Account-level attribution |
| ≤ 10 named opps → was Common Room on them first | B | Contact-level, workflow actions only, needs action logs enabled |
| "How much of all our pipeline/won did Common Room source" | C | Outcomes + activity trend, labelled correlation |

Rep action rows can't be filtered by account, contact or domain, so whole-funnel attribution isn't possible yet. Say so up front when the question needs it, and offer the closest path above. Never estimate attribution from a sample and present it as a total.

## Step 0 — Basics for every analytics call

- `filters` needs `personaIds` or `memberIds`. Whole workspace: `list_objects` objectType `Persona`, every id with null `parentId`. Team names may be abbreviated ("BDR", "AE").
- Windows: at most one year; `start`/`end` with the user's offset (`2026-09-01T00:00:00-04:00`) and `timeZone`.
- Two call shapes. Per-rep counts: `metrics: ["recordsAddedToSep"]` (etc.), no `repMetrics`/`sepDestinations` filters. Action counts and rows: `metrics: ["actions"]` or `["records"]` with `filters.repMetrics` (values: `contactsResearched`, `recordsActioned`, `recordsAddedToSep`, `tasksMarkedDone`, `tasksDisqualified`) and optionally `sepDestinations`. Mixing them errors with "applies only to repAction metrics".
- Destination names in use: `actions` by `["sepDestination"]` with `repMetrics: ["recordsAddedToSep"]`. Sequences are `addTo…Sequence`; `exportTo…` and `create…Prospect` are CRM/record creation, often sent alongside the sequence — count sequences only unless the user says otherwise.
- A play is a segment: `list_objects` objectType `Segment`, `stringFilter` on `segmentName` `like`. Near-duplicate names are common: ask, or state which one you used.

## Step 1 — Find the outcome data

1. `commonroom_get_catalog` — the response is large; extract only the `objectTypeId` (`cot_…`) of the Opportunity object ("CRM Opportunity records"), Account ("CRM Account records") and any "Opportunity Contact Role" junction. Event/Task objects, if present, are meeting candidates. No Opportunity object → stop: Salesforce opportunities aren't mapped.
2. `list_objects` objectType `CustomField`, filter `entityType` eq `<cot_id>`, properties `["id","name"]`, for the Opportunity and then the Account. Opportunity: stage, amount, type / record type, created date, close date. Account: the domain/website field. No created-date field → "sourced" timing can't be checked; say so.

Field ids go in `properties` as `cf_…`; values come back under `customFields.cf_…`.

## Step 2 — Show real values, propose a definition, confirm

1. Filter to the opp type the user means first (most workspaces are mostly renewals). Read stage values from a small list: properties `[stage]`, `limit` 50, created in the last 6 months. Then surface the rest with `stringListFilter none [stages seen so far]` until it returns nothing, and repeat once for an older window — stage names drift ("7 - Closed Won" → "Closed Won").
2. Confirm candidate values with counts: same filter + `stringListFilter any [value]`, properties `["recordCount"]`, `limit` 1; read `total`.
3. If the question is window-wide (a quarter or more, many reps), size the actions now (Step 4) so you don't ask the user to confirm timing rules that can't be applied.

Propose in one message and ask the user to confirm or edit:

```yaml
definition: <customer> v1
outcome_object: Opportunity (cot_…)
fields: { created: cf_…, close: cf_…, amount: cf_…, stage: cf_…, type: cf_… }
opp_types: [New Business]
pipeline_stages: [...]
won_stages: [...]            # every naming variant
excluded: { name_contains: ["test"] }
match: Account domain (cf_…) = action's company domain, else contact email domain
sourced_actions: recordsAddedToSep to [sequence destinations]   # and/or tasksMarkedDone
influenced_actions: [contactsResearched, recordsActioned]
timing: { sourced: first sourced action before opp created, within 90 days;
          influenced: any action before close }
```

Keep it as text the user can paste into a later session. Every answer starts with `Definition: <name>` plus any per-question overrides.

## Step 3 — Outcome numbers

- Bucket ≤ 100 opps: one call with properties `[stage, amount, created, close, "recordCount"]`, `limit` 100; count and sum yourself.
- Larger buckets: `recordCount` with `limit` 1 per bucket (month × stage group × type); amounts by paging only the amount field.
- CRM date filters: `between`/`after`/`before` with ISO dates; use the day after the window's last day as `max` (for an end-exclusive window, its `end` date itself). `op: "in"` with a duration returns nothing on these fields.
- Report $0/blank amounts separately, and compare created timestamps: several opps created in the same second are a bulk import or migration, so "created after the action" is weak evidence for them.

## Step 4 — Attribution

Size first: `query_analytics` `metrics: ["actions"]`, no `groupBy`, with the slice's filters (`personaIds` or `memberIds`, plus `segmentIds` for a play, `repMetrics`, and `repMetrics: ["recordsAddedToSep"]` with `sepDestinations` when limiting to destinations).

**A. Action-first domain match** — slice up to ~150 actions (6 pages). Bigger: narrow (one rep, one segment, one month, sequence destinations only) and tell the user what was left out.
1. Rows: `metrics: ["actions"]`, `groupBy: ["action"]`, `limit` 25 (larger pages exceed the response size), follow `cursor` to the end. Only `status: "succeeded"` rows can source (`started` and `failed` can't); a contact can appear several times.
2. Domain per row: lowercase, strip any scheme, `www.` or path (`acme.com/legal` → `acme.com`). Match on `domain` (the company); use the `contactEmail` domain only when `domain` is null, and label those matches weak — for job changers the email is often the previous employer. Drop free-mail. Keep every action per domain (`startedAt`, rep, action, `status`); step 5 labels from them, and the first touch reported is the earliest action that qualifies. Count rows with neither.
3. Matched accounts: `list_objects` objectType `Object` with the Account `cot_`, `stringListFilter any` on its domain field (≤ 50 domains per call) **and** a nested group `{"type":"and","target":"Object","objectConfigId":"<opp cot>","targetAssocPaths":null,"clauses":[type/stage filters, created after window start]}`. Properties: name, domain field.
4. Their opps: opportunity `Object` filtered by created after window start with a nested Account group, domain `any [matched domains]`. Properties: name, stage, amount, created, close.
5. Label: **sourced** = a successful sourced action on the domain before created and within the lookback; **influenced** = any action before close; else not attributed. This is account-level: the opp is at a company the rep acted on, not necessarily from those contacts.
6. Upgrade to contact-level for the matched opps with B.1: if a contact the rep acted on (`recordId`) is on the opp, say so — that's the strongest evidence this path gives.

**B. Outcome-first spot check** — ≤ 10 named opps.
1. Contacts on opps (works without action logs): `list_objects` Contact whose filter is a group with `target: "Object"`, the Opportunity Contact Role `cot_`, containing a group with `target: "Object"`, the Opportunity `cot_`, containing `stringFilter` `objectName` `eq <opp name>` (an `or` group of these for several opps; `stringListFilter` on `objectName` errors). Put the junction in explicitly; skipping it returns nothing. Names repeat ("Renewal", "Expansion"): first count opportunities with that name; if more than one matches, add the Account group (its domain) to the filter, or ask which one.
2. Only if `list_action_logs` works (test one contact; "Contact actions are not enabled" → stop here): `contactId`, `since` = created − lookback, following `nextCursor` until `hasMore` is false. Earliest `succeeded` log before created whose action matches the agreed `sourced_actions` = sourced candidate; ignore other workflow steps. Covers workflow sends and segment changes, not research. About 2 calls per contact.

**C. Correlation** — outcomes by month (Step 3) beside activity by month (`records` by `["month"]` with the sourced `repMetrics`), labelled **correlation, not attribution**. These counts include failed and in-progress sends, so label them attempts, not successful actions. A CRM lead-source field can be shown as the customer's own channel label, never as Common Room attribution. Offer path A on the top play.

## Step 5 — Present

1. `Definition: …` line.
2. Headline, e.g. "4 of 25 accounts the rep sequenced in September opened New Business opps afterwards ($130k open pipeline)."
3. Per-opp table: opp, domain, created, stage, amount, label, first touch (rep, action, date), days from first touch to opp.
4. Coverage: path, slice and what it excludes, actions counted (successful only), domain caveats (multiple domains per company, subsidiaries, job changers, unmatched rows), $0 amounts, bulk-created opps, test records.
5. For "is this play worth it": there's no control group, so say whether the evidence is thin or strong and what would firm it up (contact-level matches, a second month, a comparable play) rather than a yes/no.

## Step 6 — Save the result as a segment

Offer it when the attribution produced a list worth acting on: "accounts that opened opps after the Job Change play" (a lookalike seed for prospect) or "accounts the team sequenced that never opened one" (a re-engagement list).

1. Find the matched Account records' organizations in Common Room by domain with commonroom_list_objects (objectType Organization).
2. Create the segment with commonroom_create_segment (entityType organization, no filter), named after the definition, slice and window; add the organizations with commonroom_update_object, up to 100 per call.
3. Ask before creating: show the name and count, and check for an existing segment of that name with commonroom_list_objects. Then report what was added and anything rejected, with the reason.
